# Create custom skills
Source: https://claude.com/docs/skills/how-to

Create a custom skill for Claude: write the SKILL.md file, add resources and scripts, package the skill, and test it.

A custom skill is a folder with a `SKILL.md` file of instructions, and optionally scripts and reference files, that Claude loads when a task matches the skill's description. This guide is for anyone writing a skill of their own. It explains how to create, structure, and test one.

If you already know what the skill should do, start with the [directory structure](#directory-structure). If you're not sure a skill is the right tool, read [Decide what skill to create](#decide-what-skill-to-create) first.

> [!NOTE]
>
> Skills follow the [Agent Skills specification](https://agentskills.io/specification). See the specification for more in-depth information.

## Decide what skill to create

A skill pays off when Claude does a task for you repeatedly and you want it done the same way every time. Good candidates are tasks where you find yourself correcting Claude with the same instructions, such as a report format your team uses, a review checklist, a multi-step procedure, or work that needs a reference file or a script to come out right. A skill can also teach Claude how your team uses a tool you've connected, such as which project new issues go in and which labels and template to use in your issue tracker. Write the skill once, and Claude applies it whenever a request matches the skill's description, for you and for anyone you share it with.

A skill isn't the right tool for everything:

* **A one-off task**: describe what you want in the conversation instead
* **Live data from another service**: that's what an [MCP connector](/docs/connectors/getting-started) provides. A skill can tell Claude how to use a connector, but it can't reach the service itself
* **Instructions for every conversation**: put those in your [personal preferences or project instructions](https://support.claude.com/en/articles/10185728-understanding-claude-s-personalization-features) rather than a skill, which loads only when a task matches

To start, write down the task in one sentence and what a good result looks like. That sentence becomes the skill's `description`, and the rest becomes the instructions. If you'd rather have Claude draft the skill with you, ask it to use the [skill-creator skill](#measure-whether-the-skill-improves-the-output), then edit what it produces.

## Directory structure

A skill is a folder named after the skill. The only required file is `SKILL.md`; the other folders are optional and hold material that `SKILL.md` points Claude to. Select a file in the explorer to see what goes in it and what Claude does with it.

What goes in the skill folder

This example skill, `brand-guidelines`, has one of each kind of file a skill can carry. Select a file to read what it's for and see a minimal example.

Skill folder

brand-guidelines/

Selected file

The one required file. Its frontmatter names and describes the skill, and Claude reads the `description` to decide when the skill applies. The body holds the instructions Claude follows once it does.In this example, the skill applies Acme's brand guidelines and tells Claude where the supporting files are:

```markdown SKILL.md theme={null}
---
name: brand-guidelines
description: Apply Acme Corp brand guidelines to presentations and documents, including official colors, fonts, and logo usage.
---
Use these guidelines whenever you produce a document or deck for Acme.

1. Use the colors and fonts in the sections below.
2. For wording, follow `references/voice-and-tone.md`.
3. For slides, start from `assets/slide-template.md`.
4. Before you finish, run `python3 ${CLAUDE_SKILL_DIR}/scripts/check_contrast.py` on any color pairs you chose.
```

Longer background that Claude reads only when a step calls for it, so it doesn't crowd `SKILL.md`. Mention the file by path at the step where Claude needs it.In this example, the file holds the writing rules the instructions point to in step 2:

```markdown references/voice-and-tone.md theme={null}
# Voice and tone
- Write in the second person and the present tense.
- Prefer short sentences. Avoid exclamation marks.
- Product names are always capitalized: Acme Cloud, Acme Sync.
```

Templates, images, and data files that Claude copies or fills in rather than reads for guidance.In this example, the asset is the slide outline that step 3 tells Claude to start from:

```markdown assets/slide-template.md theme={null}
# [Deck title]
## Agenda
## [Section 1]
## [Section 2]
## Next steps
```

Code that Claude runs while following the skill, for work that is more reliable as a program than as instructions. Reference it from `SKILL.md` with `${CLAUDE_SKILL_DIR}` so the path resolves wherever the skill is installed.In this example, the script checks that a text and background color pair has enough contrast:

```python scripts/check_contrast.py theme={null}
import sys

def luminance(hex_color):
    r, g, b = (int(hex_color[i:i+2], 16) / 255 for i in (1, 3, 5))
    f = lambda c: c / 12.92 if c <= 0.03928 else ((c + 0.055) / 1.055) ** 2.4
    return 0.2126 * f(r) + 0.7152 * f(g) + 0.0722 * f(b)

fg, bg = sys.argv[1], sys.argv[2]
l1, l2 = sorted((luminance(fg), luminance(bg)), reverse=True)
ratio = (l1 + 0.05) / (l2 + 0.05)
print(f"{ratio:.2f}", "OK" if ratio >= 4.5 else "LOW")
```

As a plain tree, the same skill looks like this. The directory name must match the `name` field in your `SKILL.md`, and everything except `SKILL.md` is optional:

```text theme={null}
brand-guidelines/
├── SKILL.md              # required: frontmatter and instructions
├── references/           # optional: documentation Claude reads when a step calls for it
│   └── voice-and-tone.md
├── assets/               # optional: templates and files Claude copies or fills in
│   └── slide-template.md
└── scripts/              # optional: code Claude runs while following the skill
    └── check_contrast.py
```

## Create a `SKILL.md` file

The `SKILL.md` file must start with YAML frontmatter containing required metadata, followed by markdown instructions.

### Required fields

A `SKILL.md` file starts with YAML frontmatter that names and describes the skill:

```markdown SKILL.md theme={null}
---
name: brand-guidelines
description: Apply Acme Corp brand guidelines to presentations and documents, including official colors, fonts, and logo usage.
---
```

Both frontmatter fields are required:

| Field | Type | Description |
| :- | :- | :- |
| `name` | string | Lowercase letters, numbers, and hyphens only, up to 64 characters. Must match the skill's directory name |
| `description` | string | What the skill does and when to use it. Claude reads this to decide when to load the skill. Up to 1,024 characters, the limit in the [Agent Skills specification](https://agentskills.io/specification) |

### Write the instructions

After the frontmatter, the rest of the file is the instructions Claude follows when the skill loads, written as ordinary text. You can add headings, lists, and bold with Markdown formatting, the lightweight markup many note-taking apps use, but plain paragraphs work too. Useful things to include:

* Step-by-step procedures
* Examples of inputs and outputs
* Templates or formatting requirements
* Edge cases to handle

Keep your main `SKILL.md` under 500 lines. Move detailed reference material to separate files.

For [Claude Desktop on third-party (3P)](/docs/third-party/claude-desktop/overview) and Claude Code, use either of these forms for a dollar amount below the frontmatter in `SKILL.md`:

* **A backslash before the dollar sign, such as `\$5,000`**: both products remove the backslash. Keep the backslash out of the `description`
* **No dollar sign, such as `USD 5,000`**: Claude's output can then say USD too

Otherwise, both products can treat the `$5` in `$5,000` as an [argument placeholder](https://code.claude.com/docs/en/skills#available-string-substitutions). The `$5` can become a word that someone types after [selecting the skill with `/`](/docs/skills/overview#find-turn-on-and-use-skills) in the app's message box or at the Claude Code prompt.

### Complete example

```markdown SKILL.md theme={null}
---
name: brand-guidelines
description: Apply Acme Corp brand guidelines to presentations and documents, including official colors, fonts, and logo usage.
---

# Brand Guidelines

Apply these standards when creating presentations, documents, or marketing materials for Acme Corp.

## Brand colors

- Primary: #FF6B35 (Coral)
- Secondary: #004E89 (Navy Blue)
- Accent: #F7B801 (Gold)
- Neutral: #2E2E2E (Charcoal)

## Typography

- Headers: Montserrat Bold
- Body text: Open Sans Regular
- Size guidelines: H1 32pt, H2 24pt, Body 11pt

## Logo usage

Use the full-color logo on light backgrounds, white logo on dark backgrounds. Maintain minimum spacing of 0.5 inches around the logo.

## When to apply

Apply these guidelines when creating:
- PowerPoint presentations
- Word documents for external sharing
- Marketing materials
- Reports for clients

See the [assets/](assets/) folder for logo files and font downloads.
```

## Add resources

Claude reads all of `SKILL.md` every time the skill loads, so anything long that Claude needs only some of the time is better kept in a separate file that `SKILL.md` points to. Claude then opens that file only when a step calls for it, which keeps the skill quick to load and leaves more of the conversation for your actual task. Separate files also let a skill carry things that aren't instructions at all, such as a template to fill in or a table to look values up in. Put them in folders next to `SKILL.md`:

* **`references/`**: Additional documentation Claude can read when needed
* **`assets/`**: Templates, images, lookup tables, schemas
* **`scripts/`**: Executable code, which [Add scripts](#add-scripts) covers

Mention each file in `SKILL.md` at the step where Claude should use it, for example "Fill in `assets/report-template.md`", so Claude knows when to open it. Keep each file focused on one thing.

## Add scripts

A skill can include scripts that Claude runs while following it, in any language available where the skill runs: in Claude Code that's whatever is installed on your machine, and in chat on claude.ai it's what the code-execution environment provides. Put scripts in a `scripts/` folder inside the skill's own folder, next to `SKILL.md`. In a plugin, that looks like this:

```text theme={null}
my-plugin/
└── skills/
    └── render-chart/
        ├── SKILL.md
        └── scripts/
            └── render.py
```

In `SKILL.md`, write the script's path with `${CLAUDE_SKILL_DIR}`, for example `python3 ${CLAUDE_SKILL_DIR}/scripts/render.py`. Claude Code and Cowork replace `${CLAUDE_SKILL_DIR}` with the skill's folder when the skill loads. It's a placeholder in the skill text, not an environment variable. In chat on claude.ai, the skill's whole folder, scripts included, is copied into the code execution sandbox, so also keep the path readable relative to `SKILL.md`, such as `scripts/render.py`.

In Claude Code, running a script is a Bash tool call, so it needs your permission. When you test with [`claude -p`](https://code.claude.com/docs/en/headless), which can't stop to ask, allow the script on the command line, for example `--allowedTools "Bash(python3 /path/to/my-plugin/skills/render-chart/scripts/render.py *)"`, using the script's absolute path. Claude runs the script by its absolute path, and `Bash()` rules match the whole command line, so a rule that names the exact path approves only that script; a wildcard before the path would approve more than you intend.

Don't put API keys, passwords, or other credentials in a script or anywhere else in the skill: everyone you share the skill with receives its files. When a script needs to reach an outside service, have Claude use a [connector](/docs/connectors/getting-started) for that service instead, so each person signs in with their own account.

## Package your skill

You [upload a skill](#upload-the-skill) to Claude as a ZIP file. Put the skill directory itself at the top level of the ZIP, so the packaged file looks like this:

```
my-skill.zip
└── my-skill/
    ├── SKILL.md
    └── scripts/
```

**1. Check the directory name**

Make sure the directory name matches the `name` field in `SKILL.md`.

**2. Zip the directory from its parent folder**

Where the `zip` command is available, such as on macOS and Linux, run it from the folder that contains the skill directory, so the directory becomes the top level of the archive:

```bash theme={null}
zip -r my-skill.zip my-skill/
```

If you use another tool to create the ZIP, compress the skill folder itself rather than the files inside it.

**3. Confirm the structure**

List the archive to see how it's laid out:

```bash theme={null}
unzip -l my-skill.zip
```

If `SKILL.md` appears without the `my-skill/` prefix, you zipped the contents instead of the folder. To put the folder at the top level, zip again from the parent folder.

To check the skill's contents rather than the archive shape, [validate it before uploading](#before-uploading) with `skills-ref validate` or `claude plugin validate`, or ask Claude to review the folder against the [Agent Skills specification](https://agentskills.io/specification).

## Test your skill

Test the skill's files before you upload it, try it in Claude Code if you have it, upload it, confirm that Claude loads it, and then measure whether it improves Claude's output.

### Before uploading

Before you upload the ZIP, check the skill's files:

**1. Review SKILL.md**

Review `SKILL.md` for clarity.

**2. Check the description**

Verify the description accurately reflects when Claude should use the skill.

**3. Check referenced files**

Check that all referenced files exist.

**4. Validate the skill**

Check the frontmatter against the Agent Skills specification with the [`skills-ref` reference tool](https://github.com/agentskills/agentskills/tree/main/skills-ref). It isn't preinstalled: clone that repository and install it into a Python virtual environment as its README describes, which puts `skills-ref` on your `PATH` while the environment is active. Then, from the folder that contains the skill directory, run:

```bash theme={null}
skills-ref validate ./my-skill
```

A skill that passes prints `Valid skill: ./my-skill`. Otherwise the command lists each problem, such as a `name` that doesn't match the directory or a frontmatter field the specification doesn't define.

If the skill is inside a plugin folder, running `claude plugin validate ./my-plugin` in your terminal also parses each skill's frontmatter: it reports a `SKILL.md` whose frontmatter doesn't parse, and prints `✔ Validation passed` when the plugin passes.

### In Claude Code

If you use [Claude Code](https://code.claude.com/docs/en/overview), you can try the skill from your terminal without uploading it. Copy the skill folder into `~/.claude/skills/`, so the file sits at `~/.claude/skills/my-skill/SKILL.md`, then start `claude` in any project. Describe a task the skill's `description` covers and check that Claude uses it, or type `/my-skill` to run it directly. If Claude doesn't pick the skill up on its own, revise the description. [Extend Claude with skills](https://code.claude.com/docs/en/skills) covers the other places Claude Code loads skills from, including a project's `.claude/skills/` folder and plugins.

### Upload the skill

You can upload a skill to your own account in [claude.ai](https://claude.ai) or the [desktop app](https://claude.com/download). On [Team and Enterprise plans](https://claude.com/pricing), you need [skills turned on](/docs/skills/overview), and these settings must allow uploads:

* **The User-created skills or Members can create plugins toggle**: it must be on for the organization. To find the toggle, see [Control what members add themselves](/docs/plugins/admin#control-what-members-add-themselves)
* **Your custom role, on Enterprise**: if you have [custom roles](https://support.claude.com/en/articles/13930452-manage-custom-roles-on-enterprise-plans), at least one of them must include **Create skills**

If either one stops you, the upload choice is missing. Ask an Owner to change the setting.

To upload a skill, follow these steps:

**1. Open your skills**

In claude.ai, go to [your skills](https://claude.ai/customize/skills/yours). In the desktop app, select [**Customize**](https://claude.ai/customize) in the sidebar, then **Skills**, or select **Plugins** if the sidebar shows that instead.

**2. Choose to upload**

Select **Add**, then **Upload skill**. If the menu doesn't show **Upload skill**, select **Upload plugin**.

**3. Add the file**

Drop in your ZIP file or browse for it. You can also add a `.skill` file, or a single `.md` file whose frontmatter has the `name` and `description` fields. On the **Plugins** page, **Upload skill** starts the upload as soon as you add the file.

**4. Finish the upload**

If the page shows an **Upload** button, select it. The skill is then listed with your skills.

### After uploading

After you upload, confirm that Claude loads the skill when it should:

**1. Turn the skill on**

In claude.ai, go to [your skills](https://claude.ai/customize/skills/yours). In the desktop app, select [**Customize**](https://claude.ai/customize) in the sidebar, then **Skills**, or select **Plugins** if the sidebar shows that instead. Then turn the skill on.

**2. Try prompts that should trigger it**

Send prompts that should trigger the skill, and review Claude's thinking to confirm it's loading the skill.

**3. Iterate on the description**

Iterate on the description if Claude isn't using it when expected.

### Measure whether the skill improves the output

Trying a few prompts tells you the skill loads, not whether Claude's answers are better with it. To check that, use [`skill-creator`](https://github.com/anthropics/skills/tree/main/skills/skill-creator), a skill from Anthropic that runs your skill on test prompts you agree on, shows you the results, and helps you revise it. On claude.ai, check that skill-creator is turned on in [your skills](https://claude.ai/customize/skills/yours), then ask Claude to evaluate your skill.

`skill-creator` does more in Cowork and Claude Code than in chat:

* **Chat**: `skill-creator` works through the test prompts one at a time and shows you the results in the conversation
* **Cowork and Claude Code**: it also runs the same prompts without the skill as a baseline, runs everything in parallel, and adds pass rates, timing, and token counts so you can compare the two. In Claude Code you install it as a plugin, as [Run evals with skill-creator](https://code.claude.com/docs/en/skills#run-evals-with-skill-creator) describes

If the skill is part of a plugin, you can also test the whole plugin from the Claude Code command line with [`claude plugin eval`](https://code.claude.com/docs/en/plugin-evals), which grades eval cases you write and compares against a run without the plugin.

## Best practices

Follow these practices when you write a skill:

* **Keep it focused**: create separate skills for different workflows. Several focused skills combine better than one large skill, and Claude can use more than one in a conversation
* **Write a specific description**: say when the skill applies and include the words a request for that task would use. Claude reads the description before deciding to load the skill
* **Start with instructions**: begin with Markdown instructions and add scripts only when a step needs code
* **Show the output you expect**: include example inputs and outputs so Claude can match them
* **Test after each change**: run the skill on a real request after each significant edit, as [Test your skill](#test-your-skill) describes

For more, the Agent Skills site covers [best practices for skill creation](https://agentskills.io/skill-creation/best-practices) and [writing descriptions that trigger reliably](https://agentskills.io/skill-creation/optimizing-descriptions) in depth.

## Example skills

Anthropic's [skills repository](https://github.com/anthropics/skills/tree/main/skills) has working skills you can read and copy. These four cover the common shapes, from instructions only to instructions with reference files and scripts:

* **[brand-guidelines](https://github.com/anthropics/skills/tree/main/skills/brand-guidelines)**: a single `SKILL.md` with no scripts or reference files. A good model for a skill that is only instructions, such as a style or formatting rule
* **[internal-comms](https://github.com/anthropics/skills/tree/main/skills/internal-comms)**: instructions plus an `examples/` folder of sample documents that `SKILL.md` tells Claude to consult, the pattern from [Add resources](#add-resources)
* **[pdf](https://github.com/anthropics/skills/tree/main/skills/pdf)**: instructions, two reference files for less common tasks, and a `scripts/` folder Claude runs to fill forms and extract tables, the pattern from [Add scripts](#add-scripts)
* **[skill-creator](https://github.com/anthropics/skills/tree/main/skills/skill-creator)**: the skill that helps you write and test other skills, described in [Measure whether the skill improves the output](#measure-whether-the-skill-improves-the-output)

Copy a skill's structure rather than its contents: keep the folder layout and frontmatter, and replace the instructions with your own.

## Share or package your skill

After your skill works, you can give it to other people on its own or as part of a plugin. People you share it with should be able to read what it does, so keep the instructions and scripts plain enough to review.

* **Share or publish one skill**: on Team and Enterprise plans, open the skill from [your skills](https://claude.ai/customize/skills/yours) and use the same **Share** and **Publish to org** controls that a plugin has. They work the way [sharing a plugin with specific people](/docs/plugins/share#share-a-plugin-with-specific-people) and [publishing a plugin to your organization](/docs/plugins/share#publish-a-plugin-to-your-organization) describe
* **Package skills and connectors together**: when you want several skills, or a skill plus the connector it uses, installed together, [build a plugin](/docs/plugins/build) that contains them

## Next steps

* [Skills in Claude Code](https://code.claude.com/docs/en/skills): create and test skills from the Claude Code CLI, including the `/skills` manager
* [Plugin structure and testing](/docs/plugins/build): package your skill as a plugin so other people can install it
* [Submit your plugin](/docs/plugins/submit): submit the plugin to the directory, where Anthropic checks it before it's listed