# Skills overview
Source: https://claude.com/docs/skills/overview

Find, turn on, and use skills: directories of instructions, scripts, and resources that Claude loads to handle specific tasks

Skills are directories containing instructions, scripts, and resources that Claude dynamically loads to handle specific tasks. Each skill has a `SKILL.md` file that defines when it should be activated and what instructions Claude should follow.

This page is for people who want to find, turn on, and use skills in Claude.

> [!NOTE]
>
> * Skills are available on [Free, Pro, Max, Ultra, Team, and Enterprise plans](https://claude.com/pricing). They run in Claude's code sandbox, so **Code execution and file creation** must be on. On Free, Pro, Max, and Ultra plans, turn it on under [**Settings > Capabilities**](https://claude.ai/settings/capabilities), where it can also be named **Create and edit files**
> * On Team and Enterprise plans, **Cloud code execution and file creation** and the switch for plugins and skills must be on for your organization. If you can't find skills, ask an Owner to turn on both under [**Policy** in **Organization settings**](https://claude.ai/admin-settings/skills?tab=policy)
> * On Enterprise, if you have [custom roles](https://support.claude.com/en/articles/13930452-manage-custom-roles-on-enterprise-plans), at least one of them must also include **Code execution and file creation**
> * If you want to write a skill of your own, see [Create custom skills](/docs/skills/how-to)

For the steps, go to [Find, turn on, and use skills](#find-turn-on-and-use-skills).

## Understand how skills work

Claude doesn't read every skill in full at the start of a conversation. It works through three stages:

* **Knows what's available**: Claude sees each skill's name and one-line description
* **Loads the one that fits**: when your request matches a description, Claude reads that skill's `SKILL.md` instructions
* **Opens extra files only when needed**: if the instructions point to scripts or reference files, Claude opens them at that point

A skill's description matters because Claude sees it before using the skill.

## Find, turn on, and use skills

You find, turn on, and use skills in claude.ai or the Claude desktop app.

> [!WARNING]
>
> The most significant risks of using skills are prompt injection, which allows Claude to be manipulated to execute unintended actions, and data exfiltration, caused by malicious package code or prompt-injected data leaks. Only install skills from trusted sources. For more information, see the [security considerations for code execution](https://support.claude.com/en/articles/12111783-create-and-edit-files-with-claude#h_27fc9da35e).

**1. Open your skills**

In claude.ai, go to [your skills](https://claude.ai/customize/skills/yours). In the desktop app, select [**Customize**](https://claude.ai/customize) in the sidebar, then **Skills**, or select **Plugins** if the sidebar shows that instead. To add a skill that isn't in your list, [browse the directory](https://claude.ai/customize/skills) and select **Add** on the skill.

**2. Turn a skill on**

Skills someone shares with you, and skills you upload yourself, aren't reviewed by Anthropic. A skill's instructions and any scripts it carries run as part of your conversation, so open the skill and read its `SKILL.md` and files before you use it. To turn it on, select **Turn on** or **Enable** on the skill's row or in its three-dot menu, whichever your list shows. You can also open the skill and turn it on with the switch or the **Enable** button at the top of its page, whichever it shows.

On an Enterprise plan, a skill that someone shares with you can arrive turned on, and a notice in claude.ai tells you so. [What the people you share with get](/docs/plugins/share#what-the-people-you-share-with-get) covers when. If you don't want Claude to use the skill, turn off the switch at the top of its page, or turn the skill off from its menu if the page has no switch.

**3. Use it in a conversation**

Describe your task, and Claude loads a skill that's turned on when the task matches the skill's description. To pick one yourself, type `/` in the message box and select the skill.

Skills you install from the directory are view-only. You can use them, but you can't edit their contents. If you want to change how a skill works and its menu shows **Download**, download a copy, modify it, and [upload it as your own](/docs/skills/how-to#upload-the-skill).

Skills that come inside a plugin turn on and off with the plugin. Manage them from the plugin's page in [your plugins](https://claude.ai/customize/plugins/yours).

On Team and Enterprise plans, a skill's page can also show **Adoption** and **Activity** figures for how much your organization has used it. On those plans, when you open the skill from your own list, the page can also show a **You** figure for your own runs. [How a plugin is used in your organization](/docs/plugins/overview#track-plugin-usage-in-your-organization) explains each one.

### Remove a skill

You can remove a skill you no longer want from [your skills](https://claude.ai/customize/skills/yours).

> [!NOTE]
>
> Before you select **Remove** or **Delete**, check what it does to each of these skills:
>
> * **A skill you created or uploaded**: removing the skill deletes it, and anyone you shared the skill with loses it too. To keep a copy you can upload again, first open the menu at the top of the skill's page and select **Download**
> * **A skill someone shared directly with you**: removing the skill turns it off. The skill stays in your list so that you can turn it on again
> * **A skill you added from the directory**: removing the skill takes it off your list. You can add the skill back later

On the **Plugins** page, while a skill you created or uploaded is on, its menu has **Disable**, which turns the skill off, and **Delete**, which deletes it. While a skill someone shared directly with you is on, its menu has **Disable** in place of **Remove**.

To remove a skill, follow these steps:

**1. Open the skill**

In claude.ai, go to [your skills](https://claude.ai/customize/skills/yours). In the desktop app, select [**Customize**](https://claude.ai/customize) in the sidebar, then **Skills**, or select **Plugins** if the sidebar shows that instead. Then open the skill.

**2. Select Remove or Delete**

Open the menu at the top of the skill's page and select **Remove** or **Delete**, whichever it shows. You can't remove a skill that's part of an installed plugin, or one your organization requires or manages.

**3. Confirm**

In the dialog, select **Remove** or **Delete**.

## Types of skills

The skills available to you come from several sources:

* **Anthropic skills**: pre-built skills for creating Excel, Word, PowerPoint, and PDF documents that activate automatically when relevant
* **Partner skills**: skills from Anthropic's partners, built to work with their MCP connectors
* **Organization-provisioned skills**: skills that an Owner on a Team or Enterprise plan deploys organization-wide
* **Custom skills**: skills you create for specialized workflows, such as generating emails, applying brand guidelines, and integrating with your issue tracker

> [!NOTE]
>
> Custom skills don't move when you migrate a personal account to a Team or Enterprise organization, so download any you want to keep before you migrate. For more information, see [What moves when you migrate](https://support.claude.com/en/articles/9267400-move-your-personal-claude-account-to-a-team-or-enterprise-organization#h_4e63ef6e87).

## Compare skills with other features

| Feature | Purpose |
| - | - |
| **Skills** | Task-specific procedures that Claude loads when a request matches |
| **[Plugins](/docs/plugins/overview)** | Packages that contain several skills together with connectors, commands, and agents, so that you add them as one unit |
| **[Projects](https://support.claude.com/en/articles/9517075-what-are-projects)** | Background knowledge that's always loaded in that project's chats |
| **[MCP connectors](/docs/connectors/getting-started)** | Connections that let Claude reach external services and data |

## Use skills beyond Claude

Skills follow the [Agent Skills specification](https://agentskills.io/specification), an open standard, so a skill you write for Claude also works in other tools that adopt the specification.

## Next steps

* [Create custom skills](/docs/skills/how-to): create, structure, and test your own skill
* [Plugins](/docs/plugins/overview): add a plugin that bundles skills with connectors and commands
* [Skills in Claude Code](https://code.claude.com/docs/en/skills): create, install, and invoke skills from the Claude Code CLI
* [Skills in the Microsoft 365 add-ins](/docs/office-agents/connectors-and-skills#skills): use your skills while you work in an add-in